# Quarterly Review Prep — Jordan & Casey Miller

> **Fictional sample client.** Every name, figure, and date in this document is
> illustrative and drawn from no system. It is a sample of what `/pre-meeting`
> produces for a real household once your systems are connected. Nothing here
> was pulled from, or should ever be written to, any connected tool.

## Executive Summary

The Millers are three to five years from retirement. Equities sit 5 points
above the assigned model 60/35/5 — outside it — and the portfolio trailed its
blended benchmark by 0.3 points this quarter. The meeting is likely to turn on
whether to rebalance, a Roth conversion while Jordan's consulting income is
down, and the umbrella policy review that's been open since spring.

## Data Note

- **Sources and as-of:** CRM and portfolio platform, as of 2026-09-25; meeting notes, meetings through 8/02; email, through 9/25; planning platform, plan last updated 2026-05-14; portfolio analytics platform, run 2026-09-25.
- **Analytics subject:** built from today's holdings, saved as *Miller — Pre-Meeting 2026-09-25*.
- **Figures computed on:** $2.4M. Nothing excluded.
- **Reference:** assigned model 60/35/5, as of 2026-06-30.

---

## 1. Client Snapshot

*On a real client: pulled from your CRM (Redtail, Wealthbox, or Salesforce).*

| | |
|---|---|
| Household | Jordan (61) & Casey (58) Miller, married |
| Clients since | 2016 |
| AUM | $2.41M across 4 accounts |
| Risk profile | Moderate (60/35/5 target) |
| Upcoming dates | Jordan turns 62 in March — Social Security election window opens |

Accounts: joint brokerage ($1.12M), Jordan rollover IRA ($870K), Casey Roth
IRA ($310K), cash management ($110K).

## 2. Relationship Signals

*On a real client: sourced from meeting notes (Zocks) and CRM notes fields, each signal cited.*

- Casey mentioned in the June review that her firm may offer early-retirement
  packages this fall — revisit. *(per meeting notes, 6/11)*
- New grandchild arrived in July; the Millers asked about 529s. *(per CRM notes)*
- Jordan has sounded anxious about market headlines twice this quarter — lead
  with the plan, not the portfolio. *(per meeting notes, 8/02)*

## 3. Since We Last Met

*On a real client: open items from your CRM task list, correspondence from email.*

| Item | Owner | Status |
|---|---|---|
| Umbrella liability quote | Advisor | Open — carrier quote received, needs review |
| Update beneficiaries on rollover IRA | Millers | Done (7/18) |
| 529 options for new grandchild | Advisor | Open — draft comparison ready |

## 4. Portfolio Review

*On a real client: performance, drift, and flows pulled from your portfolio platform (Orion Connect, Addepar, or Envestnet/Tamarac). Holdings, balances, and flows can also come from your custodian (Schwab).*

**Performance (net of fees, as the platform reports it):**

| | QTD | YTD |
|---|---|---|
| Portfolio | +3.8% | +9.2% |
| Blended benchmark (60/35/5) | +4.1% | +9.6% |
| +/- | −0.3% | −0.4% |

Trailing the blended benchmark, driven by the underweight in international
equity, the top detractor the portfolio platform reports.

| Asset class | Target | Actual | Drift |
|---|---|---|---|
| Equities | 60% | 65% | +5% |
| Fixed income | 35% | 30% | −5% |
| Cash | 5% | 5% | — |

Cash: $110K (4.6% of AUM including the cash management account). No large
flows this quarter.

**Current positioning:** equity sleeve is US-heavy — roughly 80/20 domestic to
international against the model's 70/30 — with the underweight concentrated in
developed Europe. Sector mix inside that sleeve leans technology. Fixed income
is entirely domestic, as it is for most US households.

*On a real client: the three reads below come from your portfolio analytics and
risk platform, folded in on the doc's first pass.*

**Portfolio analytics:**
- *Volatility & risk drivers:* 11.2% annualised, driven by the equity overweight
  and the technology concentration — outside the 60/35/5 model's profile.
- *Stress test impact:* a hypothetical 2022-style rate shock on current
  holdings, not a forecast, costs an estimated 14.8%, about $355K, worse than
  the model by 2.1 points — outside the model's profile.
- *Allocation vs. closest model:* nearest match is Moderate Growth 65/35; the
  household sits 5 points above its assigned 60/35/5 on equity.

## 5. Planning Opportunities

- **Rebalance:** equities 5 points over the 60/35/5 target — discuss whether to
  rebalance. A trim would realize gains: the portfolio platform shows about
  $14K of unrealized long-term gains in the overweight positions.
- **Roth conversion:** Jordan's consulting income is down this year; a partial
  conversion before Social Security starts is worth modeling.
- **529 funding:** the grandchild question from July — comparison is ready.
- **59½ next year (Casey):** penalty-free access begins; no action, just flag.

**Plan snapshot** (planning platform, plan last updated 2026-05-14): Net worth
$3.2M — $3.5M assets, $0.3M liabilities · Probability of success 81% · Goals:
Retirement — $150,000 a year, starting 2030

## 6. Proposed Agenda (45 min)

1. How you're both feeling — Casey's work news, the new grandchild *(10 min)*
2. The quarter, the equity drift, and whether to rebalance *(15 min)*
3. Roth conversion opportunity *(10 min)*
4. Open items: umbrella policy, 529 *(5 min)*
5. Next steps *(5 min)*

## 7. Talking Points & Anticipated Questions

- The quarter trailed the blended benchmark by 0.3 points, driven by the
  international underweight — say so first, and plainly.
- The plan as the planning platform last ran it, in May: an 81% probability of
  success, with retirement starting in 2030.
- Expect: "Why are we behind the benchmark?" — the equity sleeve holds about
  80/20 domestic to international against the model's 70/30.
- Expect: "Should we take Social Security at 62?" — claiming age is worth
  modelling in the planning software, including how long either of you expects
  to keep working.

## 8. Action Items Draft

- [ ] Rebalance decision — confirm in meeting
- [ ] Model partial Roth conversion; send summary
- [ ] Deliver 529 comparison
- [ ] Close umbrella policy review with quote decision
